Set up and govern Claude
Admin resources for rolling Claude out to your organization: identity, governance, spend, and enablement.
Start here
Read the enterprise admin guide
The four phases of an Enterprise plan rollout: technical setup, launch, enablement, and scaling adoption.
Open the guide
Make your rollout decisions
A self-paced course on the five decisions that shape your Claude Enterprise rollout, and how to record them in a rollout plan.
Start course
Identify and enable champions
Recruit champions in each department to model real workflows and drive adoption from inside the team.
Build your program
Run structured training
Sequence kickoff sessions, role-specific workshops, and office hours for each cohort you onboard.
Plan training
Share Anthropic courses
Self-paced courses your team can take on their own time. Send the catalog with your launch announcement so everyone has a place to keep learning.
Browse courses
Learn more
- The unified Claude experience: what admins need to knowGuideGuide
- Set up and manage the new unified Claude experience for your Enterprise organization Help Center(opens in new tab)Help Center
- Claude Cowork and unified Claude security best practices Guide(opens in new tab)Guide
- What is the Enterprise plan? Help Center(opens in new tab)Help Center
- Claude Cowork enterprise admin guideGuideGuide
- The 4 Ds of AI FluencyGuideGuide
Reference
- Before you turn on single sign-on (SSO) or provisioning Help Center(opens in new tab)Help Center
- Set up single sign-on (SSO) Help Center(opens in new tab)Help Center
- Set up provisioning Help Center(opens in new tab)Help Center
- Roles and permissions Help Center(opens in new tab)Help Center
- Manage members and seats Help Center(opens in new tab)Help Center
- Custom data retention controls Help Center(opens in new tab)Help Center
- Access audit logs Help Center(opens in new tab)Help Center
- Usage analytics for Team and Enterprise plans Help Center(opens in new tab)Help Center
- Enterprise billing Help Center(opens in new tab)Help Center
- Restrict access with IP allowlisting Help Center(opens in new tab)Help Center
- Enforce tenant restrictions Help Center(opens in new tab)Help Center
- Configure session security settings Help Center(opens in new tab)Help Center
- Use connectors to extend Claude Help Center(opens in new tab)Help Center
- Use enterprise search Help Center(opens in new tab)Help Center
- Project visibility and sharing Help Center(opens in new tab)Help Center